# Changelog

## [1.4.2](https://github.com/anthropics/anthropic-sdk-typescript/compare/bedrock-sdk-v1.4.1...bedrock-sdk-v1.4.2) (2026-12-22)

### Documentation

* use Claude Sonnet 5.6 in examples

## [1.4.1](https://github.com/anthropics/anthropic-sdk-typescript/compare/bedrock-sdk-v1.4.0...bedrock-sdk-v1.4.1) (2026-12-21)

### Chores

* **internal:** share the AWS sign-in code between the AWS and Bedrock clients

## [1.4.0](https://github.com/anthropics/anthropic-sdk-typescript/compare/bedrock-sdk-v1.3.1...bedrock-sdk-v1.4.0) (2026-12-16)

### Features

* **bedrock:** support token counting on the Bedrock client


### Bug Fixes

* **bedrock:** reuse temporary AWS credentials across requests

  `AnthropicBedrock` and `AnthropicBedrockMantle` looked up AWS credentials again for every request, which meant a call to STS, SSO, the container or instance metadata endpoint, or `credential_process` each time. Credentials from the default chain that have an expiry are now kept on the client until five minutes before they expire, and shared with `withOptions()` copies that use the same profile. They are also dropped after a 401 or 403 response: that request still fails, and the next one looks them up again. Requests that start within ten seconds of a pending lookup wait for it.

  A change to `AWS_PROFILE`, `AWS_ROLE_ARN` or similar variables now takes effect at the next lookup, or on a new client. Keys in `AWS_ACCESS_KEY_ID` and `AWS_SECRET_ACCESS_KEY` are still read for every request, and credentials with no expiry are not kept. To control caching yourself, pass `providerChainResolver`, which is still called for every request.


### Chores

* **deps:** update the AWS dependencies of the Bedrock and AWS packages
* **internal:** remove unused dev dependencies

## [1.3.1](https://github.com/anthropics/anthropic-sdk-typescript/compare/bedrock-sdk-v1.3.0...bedrock-sdk-v1.3.1) (2026-12-14)

### Chores

* **internal:** tidy tests and tool configs

## [1.3.0](https://github.com/anthropics/anthropic-sdk-typescript/compare/bedrock-sdk-v1.2.1...bedrock-sdk-v1.3.0) (2026-12-09)

### Features

* support importing package.json from each package

## [1.2.1](https://github.com/anthropics/anthropic-sdk-typescript/compare/bedrock-sdk-v1.2.0...bedrock-sdk-v1.2.1) (2026-12-03)

### Chores

* **tests:** check that an API error names the URL that the Bedrock client requested

## [1.2.0](https://github.com/anthropics/anthropic-sdk-typescript/compare/bedrock-sdk-v1.1.4...bedrock-sdk-v1.2.0) (2026-12-01)

### Features

* **api:** add support for Claude Managed Agents on Amazon Bedrock

## [1.1.4](https://github.com/anthropics/anthropic-sdk-typescript/compare/bedrock-sdk-v1.1.3...bedrock-sdk-v1.1.4) (2026-11-30)

### Bug Fixes

* **bedrock:** refuse the Admin API with a clear error

  `organization` is no longer on the type of `AnthropicBedrock['beta']`, and reading it throws an `AnthropicError`.

## [1.1.3](https://github.com/anthropics/anthropic-sdk-typescript/compare/bedrock-sdk-v1.1.2...bedrock-sdk-v1.1.3) (2026-11-20)

### Bug Fixes

* **bedrock:** send the user profile ID in the request body

  Amazon Bedrock reads `user_profile_id` from the request body and ignores the `anthropic-user-profile-id` header, so a profile ID given to `AnthropicBedrock` was not applied. `AnthropicBedrock` now moves it into the body of Messages requests and no longer sends the header. A `user_profile_id` already in the body takes priority over the header.

  Some models on Bedrock do not support user profiles. A request to one of them with a profile ID now fails with a 400 error; before, the ID was ignored. Leave the ID off requests to those models.

## [1.1.2](https://github.com/anthropics/anthropic-sdk-typescript/compare/bedrock-sdk-v1.1.1...bedrock-sdk-v1.1.2) (2026-11-10)

### Bug Fixes

* **bedrock:** throw an `AnthropicError` for a model such as `;x`, `.;x` or `..;x`

## [1.1.1](https://github.com/anthropics/anthropic-sdk-typescript/compare/bedrock-sdk-v1.1.0...bedrock-sdk-v1.1.1) (2026-10-26)

### Chores

* **internal:** type-check the published declarations of every subpackage

## [1.1.0](https://github.com/anthropics/anthropic-sdk-typescript/compare/bedrock-sdk-v1.0.0...bedrock-sdk-v1.1.0) (2026-10-22)

### Features

* **api:** add support for message threads

## [1.0.0](https://github.com/anthropics/anthropic-sdk-typescript/compare/bedrock-sdk-v0.36.0...bedrock-sdk-v1.0.0) (2026-10-21)

### ⚠ BREAKING CHANGES

* **api:** add support for new API version 2026-10-21

### Features

* **api:** add support for new API version 2026-10-21

## [0.36.0](https://github.com/anthropics/anthropic-sdk-typescript/compare/bedrock-sdk-v0.35.0...bedrock-sdk-v0.36.0) (2026-10-20)

### Features

* **bedrock:** send `user_profile_id` in the request body on `AnthropicBedrockMantle` Messages and token counting requests
* **bedrock:** throw an `AnthropicError` when `userProfiles` or `beta.userProfiles` is read on `AnthropicBedrock`, which doesn't serve user profiles

## [0.35.0](https://github.com/anthropics/anthropic-sdk-typescript/compare/bedrock-sdk-v0.34.4...bedrock-sdk-v0.35.0) (2026-10-14)

### Features

* **api:** add execution_identity to Managed Agents agents
* **client:** add native support for OpenTelemetry tracing

  If your app registers a global tracer provider, the SDK will create spans with it after upgrading, and they'll be exported with the rest of your traces. Requests will also get trace context headers from the global propagator. To disable, pass `openTelemetry: false` to the client or set `ANTHROPIC_OPEN_TELEMETRY=false`. Learn more in the [documentation](https://platform.claude.com/docs/en/manage-claude/opentelemetry/sdk).


### Chores

* include the license files in the published packages
* **internal:** strip `@internal` declarations from published types

## [0.34.4](https://github.com/anthropics/anthropic-sdk-typescript/compare/bedrock-sdk-v0.34.3...bedrock-sdk-v0.34.4) (2026-10-08)

### Chores

* **ci:** check that pull requests update the changelog

## 0.34.3 (2026-10-07)

Full Changelog: [bedrock-sdk-v0.34.2...bedrock-sdk-v0.34.3](https://github.com/anthropics/anthropic-sdk-typescript/compare/bedrock-sdk-v0.34.2...bedrock-sdk-v0.34.3)

## 0.34.2 (2026-09-30)

Full Changelog: [bedrock-sdk-v0.34.1...bedrock-sdk-v0.34.2](https://github.com/anthropics/anthropic-sdk-typescript/compare/bedrock-sdk-v0.34.1...bedrock-sdk-v0.34.2)

### Chores

* **client:** deprecate sonnet 4.5 ([d72cfaf](https://github.com/anthropics/anthropic-sdk-typescript/commit/d72cfaf6a551c75d54fad0538fb5fd65fb2346d1))

## 0.34.1 (2026-09-30)

Full Changelog: [bedrock-sdk-v0.34.0...bedrock-sdk-v0.34.1](https://github.com/anthropics/anthropic-sdk-typescript/compare/bedrock-sdk-v0.34.0...bedrock-sdk-v0.34.1)

## 0.34.0 (2026-09-28)

Full Changelog: [bedrock-sdk-v0.33.8...bedrock-sdk-v0.34.0](https://github.com/anthropics/anthropic-sdk-typescript/compare/bedrock-sdk-v0.33.8...bedrock-sdk-v0.34.0)

### Features

* **api:** add claude-sonnet-5-5 ([4e77366](https://github.com/anthropics/anthropic-sdk-typescript/commit/4e7736625fd23a5607800e8de4aa3c37daa74a07))

## 0.33.8 (2026-09-22)

Full Changelog: [bedrock-sdk-v0.33.7...bedrock-sdk-v0.33.8](https://github.com/anthropics/anthropic-sdk-typescript/compare/bedrock-sdk-v0.33.7...bedrock-sdk-v0.33.8)

## 0.33.7 (2026-09-18)

Full Changelog: [bedrock-sdk-v0.33.6...bedrock-sdk-v0.33.7](https://github.com/anthropics/anthropic-sdk-typescript/compare/bedrock-sdk-v0.33.6...bedrock-sdk-v0.33.7)

### Bug Fixes

* **bedrock:** raise APIError for mid-stream exception and error frames ([#622](https://github.com/anthropics/anthropic-sdk-typescript/issues/622)) ([8a14b15](https://github.com/anthropics/anthropic-sdk-typescript/commit/8a14b15cc33c64aeb8a77fefd2594c620c7ecc23))


### Chores

* **internal:** build the sub-packages with TypeScript 6.0.3 ([8a69ff5](https://github.com/anthropics/anthropic-sdk-typescript/commit/8a69ff594ffeec3f6bd964030086b01ae5354aaf))
* **internal:** switch unit tests from jest to vitest ([788c9c6](https://github.com/anthropics/anthropic-sdk-typescript/commit/788c9c62ba2bd8180ffc7dcebd1cee14cd692d03))

## 0.33.6 (2026-09-15)

Full Changelog: [bedrock-sdk-v0.33.5...bedrock-sdk-v0.33.6](https://github.com/anthropics/anthropic-sdk-typescript/compare/bedrock-sdk-v0.33.5...bedrock-sdk-v0.33.6)

### Chores

* **internal:** move the sub-packages off ts-node and modernise their tsconfig ([1d7cd91](https://github.com/anthropics/anthropic-sdk-typescript/commit/1d7cd915ab581332085f738d1eb5ed17464004d7))

## 0.33.5 (2026-09-10)

Full Changelog: [bedrock-sdk-v0.33.4...bedrock-sdk-v0.33.5](https://github.com/anthropics/anthropic-sdk-typescript/compare/bedrock-sdk-v0.33.4...bedrock-sdk-v0.33.5)

## 0.33.4 (2026-09-04)

Full Changelog: [bedrock-sdk-v0.33.3...bedrock-sdk-v0.33.4](https://github.com/anthropics/anthropic-sdk-typescript/compare/bedrock-sdk-v0.33.3...bedrock-sdk-v0.33.4)

### Chores

* **examples:** refresh platform model IDs ([#376](https://github.com/anthropics/anthropic-sdk-typescript/issues/376)) ([2637d11](https://github.com/anthropics/anthropic-sdk-typescript/commit/2637d1198b41514f563c799bec50759cce604638))

## 0.33.3 (2026-08-27)

Full Changelog: [bedrock-sdk-v0.33.2...bedrock-sdk-v0.33.3](https://github.com/anthropics/anthropic-sdk-typescript/compare/bedrock-sdk-v0.33.2...bedrock-sdk-v0.33.3)

### Bug Fixes

* **aws,bedrock:** prefer env credentials over AWS_PROFILE ([#436](https://github.com/anthropics/anthropic-sdk-typescript/issues/436)) ([d1fd5dd](https://github.com/anthropics/anthropic-sdk-typescript/commit/d1fd5ddb7e0e33bc5dc4f87580053aea41c2ae74))
* **aws,bedrock:** sign repeated query keys correctly with SigV4 ([#409](https://github.com/anthropics/anthropic-sdk-typescript/issues/409)) ([6a7e22a](https://github.com/anthropics/anthropic-sdk-typescript/commit/6a7e22a00f947f15eecdfe5ac99d21df2ed0ffea))

## 0.33.2 (2026-08-26)

Full Changelog: [bedrock-sdk-v0.33.1...bedrock-sdk-v0.33.2](https://github.com/anthropics/anthropic-sdk-typescript/compare/bedrock-sdk-v0.33.1...bedrock-sdk-v0.33.2)

### Bug Fixes

* **bedrock:** never send ambient first-party credentials to the Mantle endpoint ([#357](https://github.com/anthropics/anthropic-sdk-typescript/issues/357)) ([a2b5737](https://github.com/anthropics/anthropic-sdk-typescript/commit/a2b5737170b31e75e01c7a0b6302374e09da8e3e))

## 0.33.1 (2026-08-19)

Full Changelog: [bedrock-sdk-v0.33.0...bedrock-sdk-v0.33.1](https://github.com/anthropics/anthropic-sdk-typescript/compare/bedrock-sdk-v0.33.0...bedrock-sdk-v0.33.1)

### Chores

* **internal:** use a single pnpm workspace lockfile ([#359](https://github.com/anthropics/anthropic-sdk-typescript/issues/359)) ([3c32145](https://github.com/anthropics/anthropic-sdk-typescript/commit/3c32145d2bc4d53888c6c6857c9af216eec95fb9))

## 0.33.0 (2026-08-19)

Full Changelog: [bedrock-sdk-v0.32.4...bedrock-sdk-v0.33.0](https://github.com/anthropics/anthropic-sdk-typescript/compare/bedrock-sdk-v0.32.4...bedrock-sdk-v0.33.0)

### Features

* **api:** Files and Skills APIs are now GA; add computer use and browser use toolsets ([ab41aa3](https://github.com/anthropics/anthropic-sdk-typescript/commit/ab41aa32b92a7964b35beb42a6be5b0bec1dd735))

## 0.32.4 (2026-08-13)

Full Changelog: [bedrock-sdk-v0.32.3...bedrock-sdk-v0.32.4](https://github.com/anthropics/anthropic-sdk-typescript/compare/bedrock-sdk-v0.32.3...bedrock-sdk-v0.32.4)

### Chores

* **internal:** empty commit to trigger builds ([#1148](https://github.com/anthropics/anthropic-sdk-typescript/issues/1148)) ([c5c1d5c](https://github.com/anthropics/anthropic-sdk-typescript/commit/c5c1d5c0f84c564dd25ea2a65488ad8b282cb603))
* **internal:** empty commit to trigger builds ([#1148](https://github.com/anthropics/anthropic-sdk-typescript/issues/1148)) ([366ca73](https://github.com/anthropics/anthropic-sdk-typescript/commit/366ca73374e8577b5c8c453ce2344a388e021a68))

## 0.32.3 (2026-08-13)

Full Changelog: [bedrock-sdk-v0.32.2...bedrock-sdk-v0.32.3](https://github.com/anthropics/anthropic-sdk-typescript/compare/bedrock-sdk-v0.32.2...bedrock-sdk-v0.32.3)

### Chores

* **internal:** empty commit to trigger builds ([#1148](https://github.com/anthropics/anthropic-sdk-typescript/issues/1148)) ([940dab8](https://github.com/anthropics/anthropic-sdk-typescript/commit/940dab810542b38bf73aeae84d6e9ceaf2a44730))

## 0.32.2 (2026-08-13)

Full Changelog: [bedrock-sdk-v0.32.1...bedrock-sdk-v0.32.2](https://github.com/anthropics/anthropic-sdk-typescript/compare/bedrock-sdk-v0.32.1...bedrock-sdk-v0.32.2)

### Bug Fixes

* **vertex,bedrock:** never send ambient first-party credentials to provider endpoints ([#287](https://github.com/anthropics/anthropic-sdk-typescript/issues/287)) ([75e5eed](https://github.com/anthropics/anthropic-sdk-typescript/commit/75e5eedc265f1ff339ae7de1e97a0f26b284a2eb))

## 0.32.1 (2026-08-07)

Full Changelog: [bedrock-sdk-v0.32.0...bedrock-sdk-v0.32.1](https://github.com/anthropics/anthropic-sdk-typescript/compare/bedrock-sdk-v0.32.0...bedrock-sdk-v0.32.1)

### Bug Fixes

* **client:** use hardcoded User-Agent strings instead of constructor names ([0b97f04](https://github.com/anthropics/anthropic-sdk-typescript/commit/0b97f04042584d234162a7ff8a5c4b8095ad800e))


### Chores

* **internal/deps:** install tsc-multi from the npm registry ([#265](https://github.com/anthropics/anthropic-sdk-typescript/issues/265)) ([c787f90](https://github.com/anthropics/anthropic-sdk-typescript/commit/c787f9022cf7ba0703bf7399dcb63e491615d2e8))
* **internal/deps:** refresh provider package dev tooling to mirror-available versions ([#268](https://github.com/anthropics/anthropic-sdk-typescript/issues/268)) ([c368b2e](https://github.com/anthropics/anthropic-sdk-typescript/commit/c368b2e6b5e9b406d40e7b69b099ec6679081685))

## 0.32.0 (2026-06-30)

Full Changelog: [bedrock-sdk-v0.31.0...bedrock-sdk-v0.32.0](https://github.com/anthropics/anthropic-sdk-typescript/compare/bedrock-sdk-v0.31.0...bedrock-sdk-v0.32.0)

### Features

* **bedrock:** pass client logger to AWS credential provider chain ([#29](https://github.com/anthropics/anthropic-sdk-typescript/issues/29)) ([9563b4b](https://github.com/anthropics/anthropic-sdk-typescript/commit/9563b4bc8ad522f9f2e73781b55f136f24550a86))

## 0.31.0 (2026-06-18)

Full Changelog: [bedrock-sdk-v0.30.2...bedrock-sdk-v0.31.0](https://github.com/anthropics/anthropic-sdk-typescript/compare/bedrock-sdk-v0.30.2...bedrock-sdk-v0.31.0)

### Features

* **stream:** lazily parse partial tool json input ([#99](https://github.com/anthropics/anthropic-sdk-typescript/issues/99)) ([e55ceee](https://github.com/anthropics/anthropic-sdk-typescript/commit/e55ceee5e3053ada96a7fe008b1fd6ebc0e42544))


### Chores

* **tests:** stop using deprecated models ([#98](https://github.com/anthropics/anthropic-sdk-typescript/issues/98)) ([65ae1af](https://github.com/anthropics/anthropic-sdk-typescript/commit/65ae1afee1bb76179c58e1758a48d668e3fcf7b3))

## 0.30.2 (2026-06-09)

Full Changelog: [bedrock-sdk-v0.30.1...bedrock-sdk-v0.30.2](https://github.com/anthropics/anthropic-sdk-typescript/compare/bedrock-sdk-v0.30.1...bedrock-sdk-v0.30.2)

### Bug Fixes

* **client:** 3p middleware ordering ([#53](https://github.com/anthropics/anthropic-sdk-typescript/issues/53)) ([2a4c339](https://github.com/anthropics/anthropic-sdk-typescript/commit/2a4c339e6887aa2e8e1278c7b22d3732cf64a76c))

## 0.30.1 (2026-06-06)

Full Changelog: [bedrock-sdk-v0.30.0...bedrock-sdk-v0.30.1](https://github.com/anthropics/anthropic-sdk-typescript/compare/bedrock-sdk-v0.30.0...bedrock-sdk-v0.30.1)

### Bug Fixes

* **client:** run middleware before request signing ([#45](https://github.com/anthropics/anthropic-sdk-typescript/issues/45)) ([95f1a4a](https://github.com/anthropics/anthropic-sdk-typescript/commit/95f1a4a406c95aa31855fa1178fedfcb19978e16))

## 0.30.0 (2026-06-05)

Full Changelog: [bedrock-sdk-v0.29.2...bedrock-sdk-v0.30.0](https://github.com/anthropics/anthropic-sdk-typescript/compare/bedrock-sdk-v0.29.2...bedrock-sdk-v0.30.0)

### Features

* **api:** mark Claude Opus 4.1 as deprecated ([4ee46f2](https://github.com/anthropics/anthropic-sdk-typescript/commit/4ee46f24cb2a5388027d7efb0b44fcb210ae8b50))
* **client:** add support for middleware ([9b01120](https://github.com/anthropics/anthropic-sdk-typescript/commit/9b011207965540211cefb19d44d758b7942aedab))

## 0.29.2 (2026-05-19)

Full Changelog: [bedrock-sdk-v0.29.1...bedrock-sdk-v0.29.2](https://github.com/anthropics/anthropic-sdk-typescript/compare/bedrock-sdk-v0.29.1...bedrock-sdk-v0.29.2)

### Bug Fixes

* align @types/node in sub-packages to fix CI build ([#1017](https://github.com/anthropics/anthropic-sdk-typescript/issues/1017)) ([9888c76](https://github.com/anthropics/anthropic-sdk-typescript/commit/9888c7691913de036fa85d25cd6707036c167a99))

## 0.29.1 (2026-04-30)

Full Changelog: [bedrock-sdk-v0.29.0...bedrock-sdk-v0.29.1](https://github.com/anthropics/anthropic-sdk-typescript/compare/bedrock-sdk-v0.29.0...bedrock-sdk-v0.29.1)

### Bug Fixes

* **bedrock:** throw APIError for error events delivered in chunk frames ([#1021](https://github.com/anthropics/anthropic-sdk-typescript/issues/1021)) ([3ae887b](https://github.com/anthropics/anthropic-sdk-typescript/commit/3ae887b89bde1721c75dc9c9812cb9ac191ffc92))

## 0.29.0 (2026-04-23)

Full Changelog: [bedrock-sdk-v0.28.1...bedrock-sdk-v0.29.0](https://github.com/anthropics/anthropic-sdk-typescript/compare/bedrock-sdk-v0.28.1...bedrock-sdk-v0.29.0)

### Features

* **bedrock:** use auth header for mantle client ([#866](https://github.com/anthropics/anthropic-sdk-typescript/issues/866)) ([aec801a](https://github.com/anthropics/anthropic-sdk-typescript/commit/aec801afc7d37d9e8ca1471748ca599b442cbce4))

## 0.28.1 (2026-04-08)

Full Changelog: [bedrock-sdk-v0.28.0...bedrock-sdk-v0.28.1](https://github.com/anthropics/anthropic-sdk-typescript/compare/bedrock-sdk-v0.28.0...bedrock-sdk-v0.28.1)

### Chores

* update @anthropic-ai/sdk dependency version ([#870](https://github.com/anthropics/anthropic-sdk-typescript/issues/870)) ([036342b](https://github.com/anthropics/anthropic-sdk-typescript/commit/036342bdbf9867e223465510d4a39146f1b721dd))

## 0.28.0 (2026-04-07)

Full Changelog: [bedrock-sdk-v0.27.0...bedrock-sdk-v0.28.0](https://github.com/anthropics/anthropic-sdk-typescript/compare/bedrock-sdk-v0.27.0...bedrock-sdk-v0.28.0)

### Features

* **client:** Create Bedrock Mantle client ([#810](https://github.com/anthropics/anthropic-sdk-typescript/issues/810)) ([2f1f4a1](https://github.com/anthropics/anthropic-sdk-typescript/commit/2f1f4a1f565a6c12afc1dd7fd98d2adf735dd68b))

## 0.27.0 (2026-04-01)

Full Changelog: [bedrock-sdk-v0.26.4...bedrock-sdk-v0.27.0](https://github.com/anthropics/anthropic-sdk-typescript/compare/bedrock-sdk-v0.26.4...bedrock-sdk-v0.27.0)

### Features

* support API keys in Bedrock SDK ([#824](https://github.com/anthropics/anthropic-sdk-typescript/issues/824)) ([be6c608](https://github.com/anthropics/anthropic-sdk-typescript/commit/be6c608bf0de9ceb2c09974b28f7f80db96ed42e))

## 0.26.4 (2026-02-19)

Full Changelog: [bedrock-sdk-v0.26.3...bedrock-sdk-v0.26.4](https://github.com/anthropics/anthropic-sdk-typescript/compare/bedrock-sdk-v0.26.3...bedrock-sdk-v0.26.4)

### Bug Fixes

* **bedrock:** eliminate race condition in AWS credential resolution ([#901](https://github.com/anthropics/anthropic-sdk-typescript/issues/901)) ([e5a101d](https://github.com/anthropics/anthropic-sdk-typescript/commit/e5a101d060cdce65872ec787e792c94799dcc295))

## 0.26.3 (2026-02-05)

Full Changelog: [bedrock-sdk-v0.26.2...bedrock-sdk-v0.26.3](https://github.com/anthropics/anthropic-sdk-typescript/compare/bedrock-sdk-v0.26.2...bedrock-sdk-v0.26.3)

### Bug Fixes

* **client:** avoid memory leak with abort signals ([53e47df](https://github.com/anthropics/anthropic-sdk-typescript/commit/53e47dfa6985e6a206c475b8c920b8a97c27e17e))

## 0.26.2 (2026-01-29)

Full Changelog: [bedrock-sdk-v0.26.1...bedrock-sdk-v0.26.2](https://github.com/anthropics/anthropic-sdk-typescript/compare/bedrock-sdk-v0.26.1...bedrock-sdk-v0.26.2)

### Chores

* **internal:** version bump ([24ecc83](https://github.com/anthropics/anthropic-sdk-typescript/commit/24ecc838b0adbb837b14fe24fac0895d81ea8891))


### Documentation

* update README with Claude branding ([#611](https://github.com/anthropics/anthropic-sdk-typescript/issues/611)) ([2a9a5f7](https://github.com/anthropics/anthropic-sdk-typescript/commit/2a9a5f7f94d2fe807bcc73aa6a3a92f8e50db763))

## 0.26.1 (2025-11-24)

Full Changelog: [bedrock-sdk-v0.26.0...bedrock-sdk-v0.26.1](https://github.com/anthropics/anthropic-sdk-typescript/compare/bedrock-sdk-v0.26.0...bedrock-sdk-v0.26.1)

### Chores

* include publishConfig in all package.json files ([4c72960](https://github.com/anthropics/anthropic-sdk-typescript/commit/4c72960c5f494317d3f88816b941ffa103bf24d5))

## 0.26.0 (2025-11-14)

Full Changelog: [bedrock-sdk-v0.25.0...bedrock-sdk-v0.26.0](https://github.com/anthropics/anthropic-sdk-typescript/compare/bedrock-sdk-v0.25.0...bedrock-sdk-v0.26.0)

### Features

* **api:** add support for structured outputs beta ([e6562d7](https://github.com/anthropics/anthropic-sdk-typescript/commit/e6562d72502030e6cf90a31192b21b23c0b03422))

## 0.25.0 (2025-09-17)

Full Changelog: [bedrock-sdk-v0.24.0...bedrock-sdk-v0.25.0](https://github.com/anthropics/anthropic-sdk-typescript/compare/bedrock-sdk-v0.24.0...bedrock-sdk-v0.25.0)

### Features

* **client:** add support for toolRunner helpers ([28f5837](https://github.com/anthropics/anthropic-sdk-typescript/commit/28f583739d4f15c202ecc88002cd8abc9d3aed76))

## 0.24.0 (2025-08-05)

Full Changelog: [bedrock-sdk-v0.23.0...bedrock-sdk-v0.24.0](https://github.com/anthropics/anthropic-sdk-typescript/compare/bedrock-sdk-v0.23.0...bedrock-sdk-v0.24.0)

### Features

* **api:** removed older deprecated models ([352a5fd](https://github.com/anthropics/anthropic-sdk-typescript/commit/352a5fd17372ac37277a2f001122973537579968))


### Chores

* **internal:** version bump ([eb97e85](https://github.com/anthropics/anthropic-sdk-typescript/commit/eb97e8577279fb150582297d2a0924a297185c3c))

## 0.23.0 (2025-07-21)

Full Changelog: [bedrock-sdk-v0.22.4...bedrock-sdk-v0.23.0](https://github.com/anthropics/anthropic-sdk-typescript/compare/bedrock-sdk-v0.22.4...bedrock-sdk-v0.23.0)

### Features

* **bedrock:** better edge runtime support ([#462](https://github.com/anthropics/anthropic-sdk-typescript/issues/462)) ([5f8d1bb](https://github.com/anthropics/anthropic-sdk-typescript/commit/5f8d1bb6a1e7a71acf7a89a090bb2296c050e1d2))


### Bug Fixes

* **bedrock:** fix lint errors ([aa40e9c](https://github.com/anthropics/anthropic-sdk-typescript/commit/aa40e9c6987a23ca964683a72fb89c9f570528bd))

## 0.22.4 (2025-07-03)

Full Changelog: [bedrock-sdk-v0.22.3...bedrock-sdk-v0.22.4](https://github.com/anthropics/anthropic-sdk-typescript/compare/bedrock-sdk-v0.22.3...bedrock-sdk-v0.22.4)

### Bug Fixes

* **bedrock:** fix bedrock logger ([f183bc9](https://github.com/anthropics/anthropic-sdk-typescript/commit/f183bc97bc5a83b0e00053740caa387a1c98c322))

## 0.22.3 (2025-06-30)

Full Changelog: [bedrock-sdk-v0.22.2...bedrock-sdk-v0.22.3](https://github.com/anthropics/anthropic-sdk-typescript/compare/bedrock-sdk-v0.22.2...bedrock-sdk-v0.22.3)

### Bug Fixes

* **client:** use proxy in bedrock when requesting credentials from AWS ([8cfd227](https://github.com/anthropics/anthropic-sdk-typescript/commit/8cfd227dd82686101ea54d5d32a0c1d6ad04d336))

## 0.22.2 (2025-06-24)

Full Changelog: [bedrock-sdk-v0.22.1...bedrock-sdk-v0.22.2](https://github.com/anthropics/anthropic-sdk-typescript/compare/bedrock-sdk-v0.22.1...bedrock-sdk-v0.22.2)

## 0.22.1 (2025-05-22)

Full Changelog: [bedrock-sdk-v0.22.0...bedrock-sdk-v0.22.1](https://github.com/anthropics/anthropic-sdk-typescript/compare/bedrock-sdk-v0.22.0...bedrock-sdk-v0.22.1)

### Chores

* **internal:** version bump ([8ebaf61](https://github.com/anthropics/anthropic-sdk-typescript/commit/8ebaf616d2e5c6aebc153f19a403dde41ab5a9f1))

## 0.22.0 (2025-05-15)

Full Changelog: [bedrock-sdk-v0.21.2...bedrock-sdk-v0.22.0](https://github.com/anthropics/anthropic-sdk-typescript/compare/bedrock-sdk-v0.21.2...bedrock-sdk-v0.22.0)

### Features

* **bedrock:** support skipAuth on Bedrock client to bypass local auth requirements ([b661c5f](https://github.com/anthropics/anthropic-sdk-typescript/commit/b661c5fe4d93fa749de5b7cbbce98dc224a68adc))


### Bug Fixes

* **bedrock:** support model names with slashes ([cb5fa8a](https://github.com/anthropics/anthropic-sdk-typescript/commit/cb5fa8a8f55ed12382aeb5f09110b0d5fefc46bb))

## 0.21.2 (2025-05-09)

Full Changelog: [bedrock-sdk-v0.21.1...bedrock-sdk-v0.21.2](https://github.com/anthropics/anthropic-sdk-typescript/compare/bedrock-sdk-v0.21.1...bedrock-sdk-v0.21.2)

### Bug Fixes

* **client:** always overwrite when merging headers ([657912a](https://github.com/anthropics/anthropic-sdk-typescript/commit/657912ad66f86e878291a4cab5436844efbb633b))

## 0.21.1 (2025-05-09)

Full Changelog: [bedrock-sdk-v0.21.0...bedrock-sdk-v0.21.1](https://github.com/anthropics/anthropic-sdk-typescript/compare/bedrock-sdk-v0.21.0...bedrock-sdk-v0.21.1)

### Chores

* sync repo ([508e385](https://github.com/anthropics/anthropic-sdk-typescript/commit/508e38511c13ba8842065d0dafbc7f462abe0322))

## 0.21.0 (2025-05-09)

Full Changelog: [bedrock-sdk-v0.20.0...bedrock-sdk-v0.21.0](https://github.com/anthropics/anthropic-sdk-typescript/compare/bedrock-sdk-v0.20.0...bedrock-sdk-v0.21.0)

### Features

* **bedrock:** add beta.messages.create() method ([faf8484](https://github.com/anthropics/anthropic-sdk-typescript/commit/faf84848e42ec02994003283bf6178aa55233531))


### Bug Fixes

* **bedrock,vertex:** update to new SDK version ([cb620bb](https://github.com/anthropics/anthropic-sdk-typescript/commit/cb620bbb60e64f27168f74db7a48ad8c2d5f953e))
* **bedrock:** correct messages beta handling ([f34d67a](https://github.com/anthropics/anthropic-sdk-typescript/commit/f34d67abca1270f04f9bbf6ce430ce67b36d4932))
* **bedrock:** don't mutate request body inputs ([4523ca9](https://github.com/anthropics/anthropic-sdk-typescript/commit/4523ca92b0fa194c2de0ac8bbc7e66873ec5e817))
* **bedrock:** update streaming util import ([01d03bf](https://github.com/anthropics/anthropic-sdk-typescript/commit/01d03bf79615de601f8bb9284df818e7d066aafa))
* **streaming:** handle more AbortError cases ([521d6cd](https://github.com/anthropics/anthropic-sdk-typescript/commit/521d6cda1c43bad9b0ef110809e0d3e7cd411a0d))
* **vertex,bedrock:** correct build script ([df895a7](https://github.com/anthropics/anthropic-sdk-typescript/commit/df895a7d7cbd51422343fca95ab9f1d58918b2a1))


### Chores

* **bedrock,vertex:** remove unsupported countTokens method ([#597](https://github.com/anthropics/anthropic-sdk-typescript/issues/597)) ([6f6db16](https://github.com/anthropics/anthropic-sdk-typescript/commit/6f6db164d2526c2fb272151f4d68140da27ce1ea))
* **bedrock:** add `skipAuth` option to allow users to let authorization be handled elsewhere ([ee58772](https://github.com/anthropics/anthropic-sdk-typescript/commit/ee587723718109797efa80b020076c43a300f1b9))
* **bedrock:** bump [@aws-sdk](https://github.com/aws-sdk) dependencies ([ff925db](https://github.com/anthropics/anthropic-sdk-typescript/commit/ff925db987a66950c997ec50b9c55e67152d1945))
* **bedrock:** bump [@aws-sdk](https://github.com/aws-sdk) dependencies ([9891107](https://github.com/anthropics/anthropic-sdk-typescript/commit/98911074a745bfefe29f26c725bf54b6e228c93c))
* **bedrock:** bump @aws-sdk/credential-providers ([9f611d6](https://github.com/anthropics/anthropic-sdk-typescript/commit/9f611d6ba8c6b3de02c3183e4f2f42d1540525f0))
* **bedrock:** bump @aws-sdk/credential-providers ([491646e](https://github.com/anthropics/anthropic-sdk-typescript/commit/491646e10a48a09c0828d0fb23908f43f38d8e6a))
* **bedrock:** bump dependency on @anthropic-ai/sdk ([2d0d4b6](https://github.com/anthropics/anthropic-sdk-typescript/commit/2d0d4b61368286581e281b604e005fc81139b6b9))
* **bedrock:** remove unsupported methods ([8bb04ed](https://github.com/anthropics/anthropic-sdk-typescript/commit/8bb04ed2370c894b080d56d37e960ad4c3dc5925))
* **internal:** migrate to eslint v9 ([1141664](https://github.com/anthropics/anthropic-sdk-typescript/commit/114166498a54e0b62cd9ea071fc736d714cefde6))


### Documentation

* use latest sonnet in example snippets ([#625](https://github.com/anthropics/anthropic-sdk-typescript/issues/625)) ([a965791](https://github.com/anthropics/anthropic-sdk-typescript/commit/a9657918aaf1246609105cbafaf4bb043b146356))

## 0.20.0 (2025-05-09)

Full Changelog: [bedrock-sdk-v0.12.6...bedrock-sdk-v0.12.7](https://github.com/anthropics/anthropic-sdk-typescript/compare/bedrock-sdk-v0.12.6...bedrock-sdk-v0.12.7)

### Bug Fixes

* **bedrock,vertex:** update to new SDK version ([cb620bb](https://github.com/anthropics/anthropic-sdk-typescript/commit/cb620bbb60e64f27168f74db7a48ad8c2d5f953e))
* **vertex,bedrock:** correct build script ([df895a7](https://github.com/anthropics/anthropic-sdk-typescript/commit/df895a7d7cbd51422343fca95ab9f1d58918b2a1))


### Chores

* **bedrock:** add `skipAuth` option to allow users to let authorization be handled elsewhere ([ee58772](https://github.com/anthropics/anthropic-sdk-typescript/commit/ee587723718109797efa80b020076c43a300f1b9))
* **bedrock:** bump [@aws-sdk](https://github.com/aws-sdk) dependencies ([ff925db](https://github.com/anthropics/anthropic-sdk-typescript/commit/ff925db987a66950c997ec50b9c55e67152d1945))
* **bedrock:** bump @aws-sdk/credential-providers ([9f611d6](https://github.com/anthropics/anthropic-sdk-typescript/commit/9f611d6ba8c6b3de02c3183e4f2f42d1540525f0))

## 0.12.6 (2025-04-28)

Full Changelog: [bedrock-sdk-v0.12.5...bedrock-sdk-v0.12.6](https://github.com/anthropics/anthropic-sdk-typescript/compare/bedrock-sdk-v0.12.5...bedrock-sdk-v0.12.6)

### Chores

* **bedrock:** bump [@aws-sdk](https://github.com/aws-sdk) dependencies ([6440e1d](https://github.com/anthropics/anthropic-sdk-typescript/commit/6440e1db992779aeead231b420a55002ec0991d1))

## 0.12.5 (2025-04-25)

Full Changelog: [bedrock-sdk-v0.12.4...bedrock-sdk-v0.12.5](https://github.com/anthropics/anthropic-sdk-typescript/compare/bedrock-sdk-v0.12.4...bedrock-sdk-v0.12.5)

### Chores

* **bedrock:** bump @aws-sdk/credential-providers ([a4d88d7](https://github.com/anthropics/anthropic-sdk-typescript/commit/a4d88d7807e2cf1a0836dc05d9deff5bfc0c665f))

## 0.12.4 (2025-01-23)

Full Changelog: [bedrock-sdk-v0.12.3...bedrock-sdk-v0.12.4](https://github.com/anthropics/anthropic-sdk-typescript/compare/bedrock-sdk-v0.12.3...bedrock-sdk-v0.12.4)

### Bug Fixes

* **bedrock:** update streaming util import ([255c059](https://github.com/anthropics/anthropic-sdk-typescript/commit/255c0599e333e6fae582255e3b0631538b168c69))

## 0.12.3 (2025-01-23)

Full Changelog: [bedrock-sdk-v0.12.2...bedrock-sdk-v0.12.3](https://github.com/anthropics/anthropic-sdk-typescript/compare/bedrock-sdk-v0.12.2...bedrock-sdk-v0.12.3)

### Chores

* **bedrock:** bump dependency on @anthropic-ai/sdk ([8745ca2](https://github.com/anthropics/anthropic-sdk-typescript/commit/8745ca2160f5af4d89e5732a44e560c5e2787aa8))

## 0.12.2 (2025-01-21)

Full Changelog: [bedrock-sdk-v0.12.1...bedrock-sdk-v0.12.2](https://github.com/anthropics/anthropic-sdk-typescript/compare/bedrock-sdk-v0.12.1...bedrock-sdk-v0.12.2)

### Chores

* **internal:** temporary revert commit ([#643](https://github.com/anthropics/anthropic-sdk-typescript/issues/643)) ([43dd43c](https://github.com/anthropics/anthropic-sdk-typescript/commit/43dd43c4c8ab69d5a60e59473af7dff5f7799048))

## 0.12.1 (2024-12-20)

Full Changelog: [bedrock-sdk-v0.12.0...bedrock-sdk-v0.12.1](https://github.com/anthropics/anthropic-sdk-typescript/compare/bedrock-sdk-v0.12.0...bedrock-sdk-v0.12.1)

### Chores

* **internal:** temporary revert commit ([#643](https://github.com/anthropics/anthropic-sdk-typescript/issues/643)) ([8057b1e](https://github.com/anthropics/anthropic-sdk-typescript/commit/8057b1eb67ccccee042a45f2efe53cccced15682))

## 0.12.0 (2024-12-17)

Full Changelog: [bedrock-sdk-v0.11.2...bedrock-sdk-v0.12.0](https://github.com/anthropics/anthropic-sdk-typescript/compare/bedrock-sdk-v0.11.2...bedrock-sdk-v0.12.0)

### Features

* **api:** general availability updates ([#631](https://github.com/anthropics/anthropic-sdk-typescript/issues/631)) ([b5c92e5](https://github.com/anthropics/anthropic-sdk-typescript/commit/b5c92e5b74c370ac3f9ba28e915bd54588a42be0))


### Chores

* **bedrock,vertex:** remove unsupported countTokens method ([#597](https://github.com/anthropics/anthropic-sdk-typescript/issues/597)) ([17b7da5](https://github.com/anthropics/anthropic-sdk-typescript/commit/17b7da5ee6f35ea2bdd53a66a662871affae6341))
* **bedrock:** remove unsupported methods ([6458dc1](https://github.com/anthropics/anthropic-sdk-typescript/commit/6458dc14544c16240a6580a21a36fcf5bde594b2))


### Documentation

* use latest sonnet in example snippets ([#625](https://github.com/anthropics/anthropic-sdk-typescript/issues/625)) ([f70882b](https://github.com/anthropics/anthropic-sdk-typescript/commit/f70882b0e8119a414b01b9f0b85fbe1ccb06f122))

## 0.11.2 (2024-11-05)

Full Changelog: [bedrock-sdk-v0.11.1...bedrock-sdk-v0.11.2](https://github.com/anthropics/anthropic-sdk-typescript/compare/bedrock-sdk-v0.11.1...bedrock-sdk-v0.11.2)

### Bug Fixes

* **bedrock:** don't mutate request body inputs ([f83b535](https://github.com/anthropics/anthropic-sdk-typescript/commit/f83b53520262219229cecc388f95d92be83c09d5))

## 0.11.1 (2024-10-23)

Full Changelog: [bedrock-sdk-v0.11.0...bedrock-sdk-v0.11.1](https://github.com/anthropics/anthropic-sdk-typescript/compare/bedrock-sdk-v0.11.0...bedrock-sdk-v0.11.1)

### Bug Fixes

* **bedrock:** correct messages beta handling ([9b57586](https://github.com/anthropics/anthropic-sdk-typescript/commit/9b57586456221f8900902b8e85c7c017959c150a))

## 0.11.0 (2024-10-22)

Full Changelog: [bedrock-sdk-v0.10.4...bedrock-sdk-v0.11.0](https://github.com/anthropics/anthropic-sdk-typescript/compare/bedrock-sdk-v0.10.4...bedrock-sdk-v0.11.0)

### Features

* **bedrock:** add beta.messages.create() method ([6317592](https://github.com/anthropics/anthropic-sdk-typescript/commit/63175920a016a2ad187dd1127d263357cf6c007e))

## 0.10.4 (2024-10-08)

Full Changelog: [bedrock-sdk-v0.10.3...bedrock-sdk-v0.10.4](https://github.com/anthropics/anthropic-sdk-typescript/compare/bedrock-sdk-v0.10.3...bedrock-sdk-v0.10.4)

### Refactors

* **types:** improve metadata type names ([#547](https://github.com/anthropics/anthropic-sdk-typescript/issues/547)) ([cef499c](https://github.com/anthropics/anthropic-sdk-typescript/commit/cef499cf3b01643f7e5e3c09524f49e198b940be))

## 0.10.3 (2024-10-04)

Full Changelog: [bedrock-sdk-v0.10.2...bedrock-sdk-v0.10.3](https://github.com/anthropics/anthropic-sdk-typescript/compare/bedrock-sdk-v0.10.2...bedrock-sdk-v0.10.3)

### Chores

* better object fallback behaviour for casting errors ([#526](https://github.com/anthropics/anthropic-sdk-typescript/issues/526)) ([4ffb2e4](https://github.com/anthropics/anthropic-sdk-typescript/commit/4ffb2e4e1f5fef3ae58d9f4c99a63e75dd459c5b))

## 0.10.2 (2024-07-29)

Full Changelog: [bedrock-sdk-v0.10.1...bedrock-sdk-v0.10.2](https://github.com/anthropics/anthropic-sdk-typescript/compare/bedrock-sdk-v0.10.1...bedrock-sdk-v0.10.2)

### Chores

* **bedrock:** use `chunk` for internal SSE parsing instead of `completion` ([#472](https://github.com/anthropics/anthropic-sdk-typescript/issues/472)) ([0f6190a](https://github.com/anthropics/anthropic-sdk-typescript/commit/0f6190a69d8986ac3779441eba43d345ec3fb342))
* **docs:** rename anthropic const to client ([#471](https://github.com/anthropics/anthropic-sdk-typescript/issues/471)) ([e1a7f9f](https://github.com/anthropics/anthropic-sdk-typescript/commit/e1a7f9f813077fb033c732c004c7bda85738a321))
* **internal:** remove old reference to check-test-server ([8dc9afc](https://github.com/anthropics/anthropic-sdk-typescript/commit/8dc9afcf00c4a38c2d85171ebceafc5f6a47c117))

## 0.10.1 (2024-06-25)

Full Changelog: [bedrock-sdk-v0.10.0...bedrock-sdk-v0.10.1](https://github.com/anthropics/anthropic-sdk-typescript/compare/bedrock-sdk-v0.10.0...bedrock-sdk-v0.10.1)

### Chores

* **internal:** replace deprecated aws-sdk packages with [@smithy](https://github.com/smithy) ([#447](https://github.com/anthropics/anthropic-sdk-typescript/issues/447)) ([4328cbf](https://github.com/anthropics/anthropic-sdk-typescript/commit/4328cbf9e64f8bfc9b95a9048b18729c9a938ba5))

## 0.10.0 (2024-05-30)

Full Changelog: [bedrock-sdk-v0.9.8...bedrock-sdk-v0.10.0](https://github.com/anthropics/anthropic-sdk-typescript/compare/bedrock-sdk-v0.9.8...bedrock-sdk-v0.10.0)

### Features

* **bedrock:** support tools ([91fc61a](https://github.com/anthropics/anthropic-sdk-typescript/commit/91fc61ae7246705d26e96a95dae38b46e9ad9290))

## 0.9.8 (2024-05-16)

Full Changelog: [bedrock-sdk-v0.9.7...bedrock-sdk-v0.9.8](https://github.com/anthropics/anthropic-sdk-typescript/compare/bedrock-sdk-v0.9.7...bedrock-sdk-v0.9.8)

### Chores

* **internal:** fix generated version numbers ([#413](https://github.com/anthropics/anthropic-sdk-typescript/issues/413)) ([ea77063](https://github.com/anthropics/anthropic-sdk-typescript/commit/ea770630897bb85caaecd39bccf478e4dd3f169c))

## 0.9.7 (2024-05-07)

Full Changelog: [bedrock-sdk-v0.9.6...bedrock-sdk-v0.9.7](https://github.com/anthropics/anthropic-sdk-typescript/compare/bedrock-sdk-v0.9.6...bedrock-sdk-v0.9.7)

### Chores

* **internal:** refactor scripts ([#404](https://github.com/anthropics/anthropic-sdk-typescript/issues/404)) ([f60e2d8](https://github.com/anthropics/anthropic-sdk-typescript/commit/f60e2d81bb241063507d2d7e728c78e78c1c5e51))

## 0.9.6 (2024-04-09)

Full Changelog: [bedrock-sdk-v0.9.5...bedrock-sdk-v0.9.6](https://github.com/anthropics/anthropic-sdk-typescript/compare/bedrock-sdk-v0.9.5...bedrock-sdk-v0.9.6)

### Chores

* **internal:** update lock files ([#377](https://github.com/anthropics/anthropic-sdk-typescript/issues/377)) ([6d239ef](https://github.com/anthropics/anthropic-sdk-typescript/commit/6d239efaca730baba374a1b49f6b1a4037b3e163))

## 0.9.5 (2024-04-04)

Full Changelog: [bedrock-sdk-v0.9.4...bedrock-sdk-v0.9.5](https://github.com/anthropics/anthropic-sdk-typescript/compare/bedrock-sdk-v0.9.4...bedrock-sdk-v0.9.5)

### Documentation

* **readme:** mention tool use ([#375](https://github.com/anthropics/anthropic-sdk-typescript/issues/375)) ([72356dd](https://github.com/anthropics/anthropic-sdk-typescript/commit/72356dd9c498344074c292ffdab602d54c4fa13e))

## 0.9.4 (2024-04-04)

Full Changelog: [bedrock-sdk-v0.9.3...bedrock-sdk-v0.9.4](https://github.com/anthropics/anthropic-sdk-typescript/compare/bedrock-sdk-v0.9.3...bedrock-sdk-v0.9.4)

### Bug Fixes

* **types:** correctly mark type as a required property in requests ([#371](https://github.com/anthropics/anthropic-sdk-typescript/issues/371)) ([a04edd8](https://github.com/anthropics/anthropic-sdk-typescript/commit/a04edd8d7f4c552281b37a44099edf432d7fcb27))

## 0.9.3 (2024-04-04)

Full Changelog: [bedrock-sdk-v0.9.2...bedrock-sdk-v0.9.3](https://github.com/anthropics/anthropic-sdk-typescript/compare/bedrock-sdk-v0.9.2...bedrock-sdk-v0.9.3)

### Chores

* **deps:** remove unused dependency digest-fetch ([#368](https://github.com/anthropics/anthropic-sdk-typescript/issues/368)) ([df1df0f](https://github.com/anthropics/anthropic-sdk-typescript/commit/df1df0f509682841c703fa1ea5062a796cfe2091))

## 0.9.2 (2024-03-29)

Full Changelog: [bedrock-sdk-v0.9.1...bedrock-sdk-v0.9.2](https://github.com/anthropics/anthropic-sdk-typescript/compare/bedrock-sdk-v0.9.1...bedrock-sdk-v0.9.2)

### Documentation

* **bedrock:** fix dead link ([#356](https://github.com/anthropics/anthropic-sdk-typescript/issues/356)) ([a953e00](https://github.com/anthropics/anthropic-sdk-typescript/commit/a953e0070698f3238b728ffe06a056a9f2d6b7ff))

## 0.9.1 (2024-03-06)

Full Changelog: [bedrock-sdk-v0.9.0...bedrock-sdk-v0.9.1](https://github.com/anthropics/anthropic-sdk-typescript/compare/bedrock-sdk-v0.9.0...bedrock-sdk-v0.9.1)

### Documentation

* remove extraneous --save and yarn install instructions ([#323](https://github.com/anthropics/anthropic-sdk-typescript/issues/323)) ([775ecb9](https://github.com/anthropics/anthropic-sdk-typescript/commit/775ecb9ef3ab17e88dabc149faa0876cd6ab5f0b))

## 0.9.0 (2024-03-04)

Full Changelog: [bedrock-sdk-v0.8.0...bedrock-sdk-v0.9.0](https://github.com/anthropics/anthropic-sdk-typescript/compare/bedrock-sdk-v0.8.0...bedrock-sdk-v0.9.0)

### Features

* **bedrock:** add messages API ([#305](https://github.com/anthropics/anthropic-sdk-typescript/issues/305)) ([8b7f89e](https://github.com/anthropics/anthropic-sdk-typescript/commit/8b7f89e1e60416f9ad5b575d43238a4259654395))

## 0.8.0 (2024-03-04)

Full Changelog: [bedrock-sdk-v0.7.1...bedrock-sdk-v0.8.0](https://github.com/anthropics/anthropic-sdk-typescript/compare/bedrock-sdk-v0.7.1...bedrock-sdk-v0.8.0)

### Features

* **messages:** add support for image inputs ([#303](https://github.com/anthropics/anthropic-sdk-typescript/issues/303)) ([7663bd6](https://github.com/anthropics/anthropic-sdk-typescript/commit/7663bd6e1a4427483cf5f13889bc5c63314e5bae))

## 0.7.1 (2024-01-31)

Full Changelog: [bedrock-sdk-v0.7.0...bedrock-sdk-v0.7.1](https://github.com/anthropics/anthropic-sdk-typescript/compare/bedrock-sdk-v0.7.0...bedrock-sdk-v0.7.1)

### Chores

* **bedrock:** move bedrock SDK to the main repo ([#274](https://github.com/anthropics/anthropic-sdk-typescript/issues/274)) ([1a565fe](https://github.com/anthropics/anthropic-sdk-typescript/commit/1a565feddd19c3dbe62f087fc9f13520bb69fc0e))
* release main ([6679340](https://github.com/anthropics/anthropic-sdk-typescript/commit/6679340c68b7f1599e5a9a543371f7426f96307a))

## 0.7.0 (2024-01-31)

This release restructures the SDK so that it relies on the main `@anthropic-ai/sdk` instead of duplicating everything.

- All subpath imports are broken, e.g. `import { Completion } from '@anthropic-ai/bedrock-sdk/resources/completions'`
- Types are no longer exported through the default import, e.g. `AnthropicBedrock.Completion`
  - e.g. AnthropicBedrock.APIError, AnthropicBedrock.HUMAN_PROMPT

However, these are all an straightforward fixes, you just have to replace `@anthropic-ai/bedrock-sdk` with `@anthropic-ai/sdk`, e.g.

```diff
- import AnthropicBedrock from '@anthropic-ai/bedrock-sdk';
+ import Anthropic from '@anthropic-ai/sdk';

- type Completion = AnthropicBedrock.Completion;
+ type Completion = Anthropic.Completion;
```

## 0.6.5 (2024-01-30)

Full Changelog: [v0.6.4...v0.6.5](https://github.com/anthropics/anthropic-bedrock-typescript/compare/v0.6.4...v0.6.5)

### Chores

* **internal:** support pre-release versioning ([#77](https://github.com/anthropics/anthropic-bedrock-typescript/issues/77)) ([b96f745](https://github.com/anthropics/anthropic-bedrock-typescript/commit/b96f745cf406677a552c863b2c5ee967f3353919))

## 0.6.4 (2024-01-25)

Full Changelog: [v0.6.3...v0.6.4](https://github.com/anthropics/anthropic-bedrock-typescript/compare/v0.6.3...v0.6.4)

### Chores

* **internal:** add internal helpers & improve build scripts ([#73](https://github.com/anthropics/anthropic-bedrock-typescript/issues/73)) ([d12b655](https://github.com/anthropics/anthropic-bedrock-typescript/commit/d12b655286e3677e4a24a5616bb633b553fa5784))
* **internal:** don't re-export streaming type ([#76](https://github.com/anthropics/anthropic-bedrock-typescript/issues/76)) ([92fb967](https://github.com/anthropics/anthropic-bedrock-typescript/commit/92fb967c40d8c730441fc3b42bef92bc478436aa))
* **internal:** minor streaming updates ([#75](https://github.com/anthropics/anthropic-bedrock-typescript/issues/75)) ([73bac4c](https://github.com/anthropics/anthropic-bedrock-typescript/commit/73bac4c4f2f6edc4b7a72274cd3146c5821b53a8))

## 0.6.3 (2024-01-19)

Full Changelog: [v0.6.2...v0.6.3](https://github.com/anthropics/anthropic-bedrock-typescript/compare/v0.6.2...v0.6.3)

### Bug Fixes

* allow body type in RequestOptions to be null ([#71](https://github.com/anthropics/anthropic-bedrock-typescript/issues/71)) ([a04f753](https://github.com/anthropics/anthropic-bedrock-typescript/commit/a04f7538e789324cebcea61476c1d745bbfc30cf))

## 0.6.2 (2024-01-18)

Full Changelog: [v0.6.1...v0.6.2](https://github.com/anthropics/anthropic-bedrock-typescript/compare/v0.6.1...v0.6.2)

### Bug Fixes

* **ci:** ignore stainless-app edits to release PR title ([#70](https://github.com/anthropics/anthropic-bedrock-typescript/issues/70)) ([c3a058c](https://github.com/anthropics/anthropic-bedrock-typescript/commit/c3a058cccfdc0f0db1fbf06c57c13374bad58015))
* **headers:** always send lowercase headers and strip undefined (BREAKING in rare cases) ([#60](https://github.com/anthropics/anthropic-bedrock-typescript/issues/60)) ([9cc4518](https://github.com/anthropics/anthropic-bedrock-typescript/commit/9cc4518ebd41d6ee438e686f4d0da2629e511796))
* **types:** accept undefined for optional client options ([#69](https://github.com/anthropics/anthropic-bedrock-typescript/issues/69)) ([cf597f6](https://github.com/anthropics/anthropic-bedrock-typescript/commit/cf597f6384337109011cd7d920b6a6530cdef74f))
* use default base url if BASE_URL env var is blank ([#64](https://github.com/anthropics/anthropic-bedrock-typescript/issues/64)) ([134bf8f](https://github.com/anthropics/anthropic-bedrock-typescript/commit/134bf8f35d6071224280c9bed6151e107fee3c93))


### Chores

* add .keep files for examples and custom code directories ([#63](https://github.com/anthropics/anthropic-bedrock-typescript/issues/63)) ([0064f30](https://github.com/anthropics/anthropic-bedrock-typescript/commit/0064f3035cf4a11645c632abf1e026ee27ac92a2))
* **internal:** debug logging for retries; speculative retry-after-ms support ([#68](https://github.com/anthropics/anthropic-bedrock-typescript/issues/68)) ([e6a95f6](https://github.com/anthropics/anthropic-bedrock-typescript/commit/e6a95f644a300c5e3d5856edcaf98c60c953e461))
* **internal:** improve type signatures ([#62](https://github.com/anthropics/anthropic-bedrock-typescript/issues/62)) ([6e24bdc](https://github.com/anthropics/anthropic-bedrock-typescript/commit/6e24bdc7ee82252243c0f83c68c5b6a363d756fc))
* **internal:** narrow type into stringifyQuery ([#65](https://github.com/anthropics/anthropic-bedrock-typescript/issues/65)) ([443febf](https://github.com/anthropics/anthropic-bedrock-typescript/commit/443febf02c4c71b28934a776da0198fdd094de8f))


### Documentation

* fix missing async in readme code sample ([#67](https://github.com/anthropics/anthropic-bedrock-typescript/issues/67)) ([a6d20eb](https://github.com/anthropics/anthropic-bedrock-typescript/commit/a6d20eb8d3d4c6be9d92afd4eb7d93ea5c661094))
* **readme:** improve api reference ([#66](https://github.com/anthropics/anthropic-bedrock-typescript/issues/66)) ([f90bbaf](https://github.com/anthropics/anthropic-bedrock-typescript/commit/f90bbaf631e9ac34fb613a43ece1f489d82f04b8))

## 0.6.1 (2023-12-20)

Full Changelog: [v0.6.0...v0.6.1](https://github.com/anthropics/anthropic-bedrock-typescript/compare/v0.6.0...v0.6.1)

### Chores

* **ci:** run release workflow once per day ([#54](https://github.com/anthropics/anthropic-bedrock-typescript/issues/54)) ([b5072dd](https://github.com/anthropics/anthropic-bedrock-typescript/commit/b5072ddc0c068737cdca2dd6ecfcb231ac7edc1b))
* **deps:** update dependency ts-jest to v29.1.1 ([#55](https://github.com/anthropics/anthropic-bedrock-typescript/issues/55)) ([946a832](https://github.com/anthropics/anthropic-bedrock-typescript/commit/946a8326410b47143f2c9e611e6b62866d5d9734))
* **deps:** update jest ([#56](https://github.com/anthropics/anthropic-bedrock-typescript/issues/56)) ([492232d](https://github.com/anthropics/anthropic-bedrock-typescript/commit/492232de92f7d79b42869ca619cc85ae4a1b7966))
* **internal:** update test examples ([#50](https://github.com/anthropics/anthropic-bedrock-typescript/issues/50)) ([33132ea](https://github.com/anthropics/anthropic-bedrock-typescript/commit/33132eaab93f2fa39cc9e975df0b0323bb486395))
* update dependencies ([#53](https://github.com/anthropics/anthropic-bedrock-typescript/issues/53)) ([4a72bd7](https://github.com/anthropics/anthropic-bedrock-typescript/commit/4a72bd7f857a7024ff0e8caf574e92998431f4f3))
* update prettier ([#52](https://github.com/anthropics/anthropic-bedrock-typescript/issues/52)) ([acfe9e4](https://github.com/anthropics/anthropic-bedrock-typescript/commit/acfe9e46299275fc14c9a704c7c048c87e0e33db))


### Documentation

* reformat README.md ([#58](https://github.com/anthropics/anthropic-bedrock-typescript/issues/58)) ([050b328](https://github.com/anthropics/anthropic-bedrock-typescript/commit/050b328725d37f5a0876704b5754953967495ada))


### Refactors

* write jest config in typescript ([#57](https://github.com/anthropics/anthropic-bedrock-typescript/issues/57)) ([bbaa155](https://github.com/anthropics/anthropic-bedrock-typescript/commit/bbaa155e6377283a12258a470d4d10da3d9ebe54))


### Build System

* specify `packageManager: yarn` ([#51](https://github.com/anthropics/anthropic-bedrock-typescript/issues/51)) ([59453e5](https://github.com/anthropics/anthropic-bedrock-typescript/commit/59453e581ad770fb1d12a7458774d7427d0b90de))

## 0.6.0 (2023-12-06)

Full Changelog: [v0.5.2...v0.6.0](https://github.com/anthropics/anthropic-bedrock-typescript/compare/v0.5.2...v0.6.0)

### Features

* **client:** support reading the base url from an env variable ([#43](https://github.com/anthropics/anthropic-bedrock-typescript/issues/43)) ([783e9a1](https://github.com/anthropics/anthropic-bedrock-typescript/commit/783e9a1c6bacbc18028ee5e052758103e7c89453))


### Bug Fixes

* bump default request timeout to 10min to match documentation ([#47](https://github.com/anthropics/anthropic-bedrock-typescript/issues/47)) ([16d2d96](https://github.com/anthropics/anthropic-bedrock-typescript/commit/16d2d960dfb8076bb41d769a35aeaec564177238))

## 0.5.2 (2023-11-28)

Full Changelog: [v0.5.1...v0.5.2](https://github.com/anthropics/anthropic-bedrock-typescript/compare/v0.5.1...v0.5.2)

## 0.5.1 (2023-11-24)

Full Changelog: [v0.5.0...v0.5.1](https://github.com/anthropics/anthropic-bedrock-typescript/compare/v0.5.0...v0.5.1)

### Chores

* **internal:** remove file import and conditionally run prepare ([#39](https://github.com/anthropics/anthropic-bedrock-typescript/issues/39)) ([546295e](https://github.com/anthropics/anthropic-bedrock-typescript/commit/546295e63e5d0c373f7f84d36b98cf8094c2c5c8))

## 0.5.0 (2023-11-21)

Full Changelog: [v0.4.1...v0.5.0](https://github.com/anthropics/anthropic-bedrock-typescript/compare/v0.4.1...v0.5.0)

### Features

* allow installing package directly from github ([#37](https://github.com/anthropics/anthropic-bedrock-typescript/issues/37)) ([758b62f](https://github.com/anthropics/anthropic-bedrock-typescript/commit/758b62f86b7d62229f9f41c931c03eebc16d03fc))


### Chores

* **ci:** fix publish-npm ([#35](https://github.com/anthropics/anthropic-bedrock-typescript/issues/35)) ([03ca66d](https://github.com/anthropics/anthropic-bedrock-typescript/commit/03ca66d6a9b9d7fcc7f930c62535d162e46917ea))
* **internal:** don't call prepare in dist ([#38](https://github.com/anthropics/anthropic-bedrock-typescript/issues/38)) ([21038f6](https://github.com/anthropics/anthropic-bedrock-typescript/commit/21038f62cf3dafda7cf9f79d5694bd2e89392bc6))

## 0.4.1 (2023-11-14)

Full Changelog: [v0.4.0...v0.4.1](https://github.com/anthropics/anthropic-bedrock-typescript/compare/v0.4.0...v0.4.1)

### Chores

* **ci:** update release-please config ([#29](https://github.com/anthropics/anthropic-bedrock-typescript/issues/29)) ([9f932f7](https://github.com/anthropics/anthropic-bedrock-typescript/commit/9f932f7091d3c0a31c650d326c7669ee90c534ee))
* **docs:** fix github links ([#31](https://github.com/anthropics/anthropic-bedrock-typescript/issues/31)) ([8c433fd](https://github.com/anthropics/anthropic-bedrock-typescript/commit/8c433fdde7c618afc7b5ecd32c85eb06dd0f048b))
* **internal:** update APIResource structure ([#34](https://github.com/anthropics/anthropic-bedrock-typescript/issues/34)) ([c85a2e3](https://github.com/anthropics/anthropic-bedrock-typescript/commit/c85a2e3bfa8d95ea2d7444d32ba884984b7e61e7))
* **internal:** update jest config ([#33](https://github.com/anthropics/anthropic-bedrock-typescript/issues/33)) ([a46da67](https://github.com/anthropics/anthropic-bedrock-typescript/commit/a46da679e8f40600fa37c0de3a90c633b78356eb))
* **internal:** update tsconfig ([#32](https://github.com/anthropics/anthropic-bedrock-typescript/issues/32)) ([b9295df](https://github.com/anthropics/anthropic-bedrock-typescript/commit/b9295dff2a3aa721f057d64dfc41eaf7d6bd0f6c))

## 0.4.0 (2023-11-04)

Full Changelog: [v0.3.0...v0.4.0](https://github.com/anthropics/anthropic-bedrock-typescript/compare/v0.3.0...v0.4.0)

### Features

* **client:** allow binary returns ([#27](https://github.com/anthropics/anthropic-bedrock-typescript/issues/27)) ([d9e84a1](https://github.com/anthropics/anthropic-bedrock-typescript/commit/d9e84a1f8d25d43f3eb256723bfb89cf0d354453))
* **github:** include a devcontainer setup ([#26](https://github.com/anthropics/anthropic-bedrock-typescript/issues/26)) ([c37cf14](https://github.com/anthropics/anthropic-bedrock-typescript/commit/c37cf14409464bceeacb97cb6f8e098a1bfefd2d))


### Chores

* **internal:** update gitignore ([#22](https://github.com/anthropics/anthropic-bedrock-typescript/issues/22)) ([d448991](https://github.com/anthropics/anthropic-bedrock-typescript/commit/d448991a6f24c0a50f686380957473bfa2cd13b7))
* small cleanups ([#25](https://github.com/anthropics/anthropic-bedrock-typescript/issues/25)) ([d18cfcb](https://github.com/anthropics/anthropic-bedrock-typescript/commit/d18cfcb28428ca944b423ea515d046720553c28d))


### Documentation

* document customizing fetch ([#28](https://github.com/anthropics/anthropic-bedrock-typescript/issues/28)) ([878bd1b](https://github.com/anthropics/anthropic-bedrock-typescript/commit/878bd1b240dc319e3ab37b7e8b4fe96eb155688a))
* fix github links ([#24](https://github.com/anthropics/anthropic-bedrock-typescript/issues/24)) ([9560ba7](https://github.com/anthropics/anthropic-bedrock-typescript/commit/9560ba7c165d373a23d77d8d14a864845e2dc721))

## 0.3.0 (2023-10-25)

Full Changelog: [v0.2.0...v0.3.0](https://github.com/anthropics/anthropic-bedrock-typescript/compare/v0.2.0...v0.3.0)

### Features

* **client:** adjust retry behavior to be exponential backoff ([#18](https://github.com/anthropics/anthropic-bedrock-typescript/issues/18)) ([51d3a6e](https://github.com/anthropics/anthropic-bedrock-typescript/commit/51d3a6e8ab71ba935bd71b497d83df1896835199))


### Bug Fixes

* typo in build script ([#21](https://github.com/anthropics/anthropic-bedrock-typescript/issues/21)) ([b86502d](https://github.com/anthropics/anthropic-bedrock-typescript/commit/b86502d913b2d607c49db9fc1c5656d2a089e7a9))

## 0.2.0 (2023-10-19)

Full Changelog: [v0.1.2...v0.2.0](https://github.com/anthropics/anthropic-bedrock-typescript/compare/v0.1.2...v0.2.0)

### Features

* handle 204 No Content gracefully ([#17](https://github.com/anthropics/anthropic-bedrock-typescript/issues/17)) ([f11420b](https://github.com/anthropics/anthropic-bedrock-typescript/commit/f11420b2a9e2b9a127194bd811708f9f010447b5))

## 0.1.2 (2023-10-17)

Full Changelog: [v0.1.1...v0.1.2](https://github.com/anthropics/anthropic-bedrock-typescript/compare/v0.1.1...v0.1.2)

### Bug Fixes

* import web-streams-polyfill without overriding globals ([#13](https://github.com/anthropics/anthropic-bedrock-typescript/issues/13)) ([30db709](https://github.com/anthropics/anthropic-bedrock-typescript/commit/30db7098fea0154c8dcb484bfee2ed5c4ec946aa))

## 0.1.1 (2023-10-16)

Full Changelog: [v0.1.0...v0.1.1](https://github.com/anthropics/anthropic-bedrock-typescript/compare/v0.1.0...v0.1.1)

### Bug Fixes

* improve status code in error messages ([#9](https://github.com/anthropics/anthropic-bedrock-typescript/issues/9)) ([aa3f1b0](https://github.com/anthropics/anthropic-bedrock-typescript/commit/aa3f1b01ee5d9161c793f3f263fc5b297d1d1258))


### Chores

* add case insensitive get header function ([#4](https://github.com/anthropics/anthropic-bedrock-typescript/issues/4)) ([b7309b1](https://github.com/anthropics/anthropic-bedrock-typescript/commit/b7309b10201e048f726993c70bbf075f6927cabe))
* **internal:** add debug logs for stream responses ([#8](https://github.com/anthropics/anthropic-bedrock-typescript/issues/8)) ([b8763a7](https://github.com/anthropics/anthropic-bedrock-typescript/commit/b8763a73376e2a1ddb9073b649d4aacfad27bf69))
* update comment ([#6](https://github.com/anthropics/anthropic-bedrock-typescript/issues/6)) ([7361f09](https://github.com/anthropics/anthropic-bedrock-typescript/commit/7361f09aa5430d8dcd8193dc599ea9fa75d17e4e))


### Documentation

* organisation -&gt; organization (UK to US English) ([#11](https://github.com/anthropics/anthropic-bedrock-typescript/issues/11)) ([5cbea8e](https://github.com/anthropics/anthropic-bedrock-typescript/commit/5cbea8e9ef936b314617765d7bc2dbb2c3d98eac))

## 0.1.0 (2023-10-12)

Full Changelog: [v0.0.1...v0.1.0](https://github.com/anthropics/anthropic-bedrock-typescript/compare/v0.0.1...v0.1.0)

### Features

* **init:** initial commit ([#1](https://github.com/anthropics/anthropic-bedrock-typescript/issues/1)) ([17f9073](https://github.com/anthropics/anthropic-bedrock-typescript/commit/17f9073f1545f9f578e67c56f827322a7691ca21))
