# <img src=".github/logo.svg" alt="" width="32"> Anthropic SDK for AWS Bedrock

[![NPM version](https://img.shields.io/npm/v/@anthropic-ai/bedrock-sdk.svg?color=blue)](https://npmjs.org/package/@anthropic-ai/bedrock-sdk)

This library provides convenient access to the Claude API via AWS Bedrock. See the [documentation](https://platform.claude.com/docs/en/build-with-claude/claude-on-amazon-bedrock) for more details.

For the direct Claude API at api.anthropic.com, see [`@anthropic-ai/sdk`](https://github.com/anthropics/anthropic-sdk-typescript).

## Installation

```sh
npm install @anthropic-ai/bedrock-sdk
```

## Usage

<!-- prettier-ignore -->
```js
import { AnthropicBedrock } from '@anthropic-ai/bedrock-sdk';

// Note: this assumes you have configured AWS credentials in a way
// that the AWS Node SDK will recognise, typicaly a shared `~/.aws/credentials`
// file or `AWS_ACCESS_KEY_ID` & `AWS_SECRET_ACCESS_KEY` environment variables.
//
// https://docs.aws.amazon.com/sdk-for-javascript/v3/developer-guide/setting-credentials-node.html
const client = new AnthropicBedrock();

async function main() {
  const message = await client.messages.create({
    model: 'global.anthropic.claude-sonnet-5-6',
    messages: [
      {
        role: 'user',
        content: 'Hello!',
      },
    ],
    max_tokens: 1024,
  });
  console.log(message);
}

main();
```

### Custom Credential Provider (for non-Node environments)

For non-Node environments like Vercel Edge Runtime where the default AWS credential provider chain isn't available, you can provide a custom credential resolver:

```js
import { AnthropicBedrock } from '@anthropic-ai/bedrock-sdk';

const customCredentialProvider = async () => {
  // Return an object that implements the AwsCredentialIdentityProvider interface
  return {
    accessKeyId: 'your-aws-access-key-id',
    secretAccessKey: 'your-aws-secret-access-key',
    sessionToken: 'your-aws-session-token', // Optional, if using temporary credentials
  };
};

const client = new AnthropicBedrock({
  awsRegion: 'us-east-1',
  providerChainResolver: async () => {
    return customCredentialProvider;
  },
});
```

For more details on how to use the SDK, see the [README.md for the main Anthropic SDK](https://github.com/anthropics/anthropic-sdk-typescript/tree/main#readme) which this library extends.

## Requirements

TypeScript >= 4.5 is supported.

The following runtimes are supported:

- Node.js 18 LTS or later ([non-EOL](https://endoflife.date/nodejs)) versions.
- Deno v1.28.0 or higher, using `import { AnthropicBedrock } from "npm:@anthropic-ai/bedrock-sdk"`.
- Bun 1.0 or later.
- Cloudflare Workers.
- Vercel Edge Runtime.
- Jest 28 or greater with the `"node"` environment (`"jsdom"` is not supported at this time).
- Nitro v2.6 or greater.

Note that React Native is not supported at this time.

If you are interested in other runtime environments, please open or upvote an issue on GitHub.
